---
title: Claude Opus 4.6
url: https://platform.claude.com/docs/en/models/opus-4-6/overview
description: "Claude Opus 4.6 reference: lifecycle status, model IDs on every platform, context window, output limits, pricing, and migration resources. Claude Opus 4.6 is a legacy model; Claude Opus 5.6 is the current Opus model."
---

**Legacy.** Released February 5, 2026.

Although Claude Opus 4.6 is still available, you should consider migrating to Claude Opus 5.6. [See Claude Opus 5.6](https://platform.claude.com/docs/en/models/opus-5-6/overview) · [Migrate to Claude Opus 5.6](https://platform.claude.com/docs/en/models/opus-5-6/migration-guide#migrating-from-claude-opus-46)

Model ID: `claude-opus-4-6`

Context window: 1M tokens · Max output: 128K tokens · Input pricing: $5 / MTok · Output pricing: $25 / MTok

[Announcement](https://www.anthropic.com/news/claude-opus-4-6)

## How it compares to the current lineup

| Model | Context | Max output | Price / MTok | Thinking | Default effort | Knowledge cutoff |
| :---- | :---- | :---- | :---- | :---- | :---- | :---- |
| [Claude Fable 5.2](https://platform.claude.com/docs/en/models/fable-5-2/overview) | 1M | 128K | $8 / $40 | Adaptive (always on) | `high` | Jun 2026 |
| [Claude Opus 5.6](https://platform.claude.com/docs/en/models/opus-5-6/overview) | 1M | 128K | $4 / $20 | Adaptive (always on) | `medium` | Oct 2026 |
| **Claude Opus 4.6** (this model) | 1M | 128K | $5 / $25 | Adaptive (extended deprecated) | `high` | May 2025 |
| [Claude Sonnet 5.6](https://platform.claude.com/docs/en/models/sonnet-5-6/overview) | 1M | 128K | $2 / $10 | Adaptive (always on) | `medium` | Oct 2026 |
| [Claude Haiku 5.5](https://platform.claude.com/docs/en/models/haiku-5-5/overview) | 1M | 128K | From $0.10 / $0.50 | Adaptive | `medium` | Jun 2026 |

* **Context:** 1M tokens is roughly 555k words or 2.5M Unicode characters on the current tokenizer (introduced with Claude Opus 4.7); models before it fit about 750k words in 1M tokens. 200k tokens is roughly 150k words.
* **Max output:** Synchronous Messages API limit. On the Message Batches API, Claude Opus 5.5, Claude Opus 5, Claude Sonnet 5.5, Claude Sonnet 5, Claude Haiku 5.5, Claude Opus 4.8, Claude Opus 4.7, Claude Opus 4.6, and Claude Sonnet 4.6 support up to 300k output tokens with the output-300k-2026-03-24 beta header.
* **Price / MTok:** Input / output, base price per million tokens. Batch API requests are 50% off; prompt caching reads cost 10% of the base input price (2.5% on Claude Fable 5.2, Claude Mythos 5.2, Claude Fable 5.1, and Claude Mythos 5.1, 5% on Claude Opus 5.6, Claude Opus 5.5, Claude Sonnet 5.6, and Claude Sonnet 5.5). See Pricing for the full list.
* **Thinking:** Adaptive thinking lets the model decide how much to think, steered by effort. Extended thinking is the manual budget\_tokens mode on earlier models.
* **Default effort:** The effort parameter’s default on the Claude API. Models without a value don’t support the parameter.
* **Knowledge cutoff:** Reliable knowledge cutoff: the date through which the model’s knowledge is most extensive and reliable.

## Specifications

### Model IDs

| Platform | Model ID |
| :---- | :---- |
| Claude API | `claude-opus-4-6` |
| [Amazon Bedrock (bedrock-runtime)](https://platform.claude.com/docs/en/build-with-claude/claude-on-amazon-bedrock-legacy) | `global.anthropic.claude-opus-4-6-v1` |
| [Claude Models on Google Cloud (Google managed)](https://platform.claude.com/docs/en/build-with-claude/claude-models-on-google-cloud/google-managed) | `claude-opus-4-6` |
| [Microsoft Foundry](https://platform.claude.com/docs/en/build-with-claude/claude-in-microsoft-foundry) | `claude-opus-4-6` |
| [Claude Platform on AWS](https://platform.claude.com/docs/en/build-with-claude/claude-platform-on-aws) | `claude-opus-4-6` |
| [Claude Models on Google Cloud (Anthropic managed)](https://platform.claude.com/docs/en/build-with-claude/claude-models-on-google-cloud/anthropic-managed) | `claude-opus-4-6` |

### Pricing

| Feature | Value |
| :---- | :---- |
| Input | $5 / MTok |
| Output | $25 / MTok |
| [5m cache write](https://platform.claude.com/docs/en/build-with-claude/prompt-caching) | $6.25 / MTok |
| [1h cache write](https://platform.claude.com/docs/en/build-with-claude/prompt-caching) | $10 / MTok |
| [Cache read](https://platform.claude.com/docs/en/build-with-claude/prompt-caching) | $0.50 / MTok |
| [Batch API](https://platform.claude.com/docs/en/build-with-claude/batch-processing) | 50% discount on input and output |

[Full price list](https://platform.claude.com/docs/en/about-claude/pricing)

### Capabilities

| Feature | Value |
| :---- | :---- |
| [Context window](https://platform.claude.com/docs/en/build-with-claude/context-windows) | 1M tokens |
| Max output | 128K tokens |
| [Max output (Batch API, beta)](https://platform.claude.com/docs/en/build-with-claude/batch-processing#extended-output-beta) | 300K tokens |
| [Thinking](https://platform.claude.com/docs/en/build-with-claude/thinking) | Adaptive (extended deprecated) |
| [Default effort](https://platform.claude.com/docs/en/build-with-claude/effort) | `high` |
| Input → output | Text and images → text |
| Reliable knowledge cutoff | May 2025 |
| Training data cutoff | Aug 2025 |

### Availability

| Feature | Value |
| :---- | :---- |
| [Status](https://platform.claude.com/docs/en/about-claude/model-deprecations) | Active (legacy) |
| Released | February 5, 2026 |
| Retirement | Not sooner than February 5, 2027 |
| Platforms | Claude API, [Amazon Bedrock (bedrock-runtime)](https://platform.claude.com/docs/en/build-with-claude/claude-on-amazon-bedrock-legacy), [Claude Models on Google Cloud (Google managed)](https://platform.claude.com/docs/en/build-with-claude/claude-models-on-google-cloud/google-managed), [Microsoft Foundry](https://platform.claude.com/docs/en/build-with-claude/claude-in-microsoft-foundry), [Claude Platform on AWS](https://platform.claude.com/docs/en/build-with-claude/claude-platform-on-aws), [Claude Models on Google Cloud (Anthropic managed)](https://platform.claude.com/docs/en/build-with-claude/claude-models-on-google-cloud/anthropic-managed) |

## Resources

<CardGroup cols={3}>
  <Card title="Migrate to Claude Opus 5.6" icon="arrows-left-right" href="https://platform.claude.com/docs/en/models/opus-5-6/migration-guide#migrating-from-claude-opus-46">
    What changes when moving from Claude Opus 4.6 to Claude Opus 5.6.
  </Card>

  <Card title="Claude Opus 5.6" icon="arrow-right" href="https://platform.claude.com/docs/en/models/opus-5-6/overview">
    The current Opus model: overview, specs, and resources.
  </Card>
</CardGroup>

## Reference

<CardGroup cols={3}>
  <Card title="System prompt" icon="text" href="https://platform.claude.com/docs/en/release-notes/system-prompts/overview#claude-opus-4-6">
    The system prompt Claude Opus 4.6 uses on claude.ai and the Claude apps.
  </Card>

  <Card title="System card" icon="file" href="https://www.anthropic.com/claude-opus-4-6-system-card">
    Safety evaluations and deployment decisions for Claude Opus 4.6.
  </Card>

  <Card title="Pricing" icon="coins" href="https://platform.claude.com/docs/en/about-claude/pricing">
    Full price list, including batch discounts and prompt caching rates.
  </Card>

  <Card title="Model IDs and versioning" icon="fingerprint" href="https://platform.claude.com/docs/en/about-claude/models/model-ids-and-versions">
    How model IDs, aliases, and pinned snapshots work.
  </Card>

  <Card title="Model deprecations" icon="clock" href="https://platform.claude.com/docs/en/about-claude/model-deprecations">
    Lifecycle status and retirement commitments for every Claude model.
  </Card>

  <Card title="Amazon Bedrock (bedrock-runtime)" icon="cloud" href="https://platform.claude.com/docs/en/build-with-claude/claude-on-amazon-bedrock-legacy">
    Claude Opus 4.6 is on the `bedrock-runtime` endpoint (the InvokeModel and Converse APIs), with Bedrock-style model IDs.
  </Card>
</CardGroup>